---
# generated by https://github.com/hashicorp/terraform-plugin-docs
page_title: "Anthropic Provider"
description: |-
  The Anthropic provider manages resources in your Anthropic organization, such as workspaces and service accounts. It also manages Claude Managed Agents resources, such as agents, environments, and vaults.
---

# Anthropic Provider

-> **Public beta.** This provider is beta pre-release software, provided under your agreement with Anthropic, such as the [Commercial Terms of Service](https://www.anthropic.com/legal/commercial-terms), and the Beta Services section of the [Service Specific Terms](https://www.anthropic.com/legal/service-specific-terms).
As we continue development, there may be breaking changes that require updates to your configuration.
**We'd love your feedback!** Please share any suggestions, bug reports, feature requests, or general thoughts by [filing an issue](https://github.com/anthropics/terraform-provider-anthropic/issues/new).

The Anthropic provider manages resources in your Anthropic organization, such as workspaces and service accounts. It also manages Claude Managed Agents resources, such as agents, environments, and vaults.

For a guided setup, see [Terraform provider](https://platform.claude.com/docs/en/cli-sdks-libraries/sdks/terraform) in the Claude Platform docs.

## Installation

```terraform
terraform {
  required_providers {
    anthropic = {
      source = "anthropics/anthropic"
    }
  }
}
```

You need [Terraform](https://developer.hashicorp.com/terraform/install) 1.0 or later (1.11 or later to set write-only secrets).

`anthropics/anthropic` is the only official source address for this provider.
A provider runs with access to your Anthropic credentials, and one installed from any other address could read them.

## Example Usage

```terraform
provider "anthropic" {
  # The organization to manage. `ant auth status` shows its ID.
  organization_id = "00000000-0000-0000-0000-000000000000"

  # Optional: also pins the workspace the resources live in.
  # workspace_id = "wrkspc_00000000000000000000000"
}

# A second credential. Set `provider = anthropic.research` on a resource to use it.
provider "anthropic" {
  alias           = "research"
  organization_id = "00000000-0000-0000-0000-000000000000"
  profile         = "research" # ant auth login --profile research
}
```

## Authentication

With the default `platform`, a provider block uses the first of these credentials that is set:

1. `api_key`, `auth_token`, or `profile` in the block
2. `ANTHROPIC_API_KEY`
3. `ANTHROPIC_AUTH_TOKEN`
4. The [`ant` CLI](https://platform.claude.com/docs/en/cli-sdks-libraries/cli/quickstart) profile named by `ANTHROPIC_PROFILE`
5. Workload identity federation: `ANTHROPIC_FEDERATION_RULE_ID`, `ANTHROPIC_ORGANIZATION_ID`, and `ANTHROPIC_IDENTITY_TOKEN_FILE`. In CI, use a federation profile instead of these variables.
6. The `ant` CLI's active profile

The credential you need depends on the resource:

| Resources | Credential |
| --- | --- |
| Workspaces, workspace members, external keys, and external storage | A profile with the `org:admin` scope or an Admin API key |
| Organization webhooks | An Admin API key, or a profile with the `org:admin` scope that is tied to the default workspace |
| Service accounts and federation | A profile with the `org:admin` scope |
| Telemetry destinations | A profile with the `org:admin` scope. An Admin API key can read them but can't create, change, or delete them. |
| RBAC, plugin marketplaces, and Claude Tag | An [Enterprise Admin API key](https://platform.claude.com/docs/en/manage-claude/admin-api-keys#create-a-key-for-a-claude-enterprise-organization) with that feature's [scopes](https://platform.claude.com/docs/en/manage-claude/enterprise-admin-api-key-scopes) |
| Claude Managed Agents | An API key or profile for the workspace |
| MCP tunnels and their certificates | A federation profile with the `workspace:manage_tunnels` or `org:admin` scope |

To set up a profile, a CI pipeline, or several identities, see [Authenticate the Terraform provider](https://platform.claude.com/docs/en/cli-sdks-libraries/sdks/terraform/authentication).
For other kinds of keys and their limits, see [Credentials for each resource](https://platform.claude.com/docs/en/cli-sdks-libraries/sdks/terraform/behavior#credentials-for-each-resource).

## Security

- **State and plans.** Terraform state and plan output contain your configuration in plain text, including system prompts, tool schemas, memory content, and inline skill files. To protect both, see [Manage sensitive data](https://developer.hashicorp.com/terraform/language/manage-sensitive-data).
- **Secrets.** Arguments that end in `_wo`, such as vault credential secrets, are write-only and never stored in state. A saved plan still contains any secret written in your configuration or passed through an ordinary variable, so pass secrets through variables declared with `ephemeral = true`.
- **MCP server URLs.** State contains the MCP server URLs of every agent that Terraform reads, including the agents that `anthropic_beta_agents` lists. Put tokens in a vault credential instead of the URL.
- **Credentials on the machine.** Provisioners, `external` data sources, and other providers can read the Anthropic credentials in your environment and in `~/.config/anthropic`. Run only configurations and modules that you trust.
- **Least privilege.** Prefer workload identity federation or a key scoped to one workspace. With an organization-level credential, pin every module's version, commit `.terraform.lock.hcl`, and review changes to both.

## AWS and Google Cloud

Set `platform` to manage resources on Claude Models on Google Cloud (Anthropic managed) or Claude Platform on AWS.
Both need the `workspace_id` of an existing workspace and use your cloud credentials.
On AWS, use an IAM role [limited to the workspaces and actions](https://platform.claude.com/docs/en/api/claude-platform-on-aws-iam-actions#example-policies) that your configuration needs. Allow `aws-external-anthropic:ListModels` so that the provider can check `workspace_id`.
For setup, see [Cloud platforms](https://platform.claude.com/docs/en/cli-sdks-libraries/sdks/terraform/authentication#cloud-platforms).

```terraform
provider "anthropic" {
  platform       = "aws"
  aws_region     = "us-east-1"
  aws_account_id = "123456789012"
  workspace_id   = "wrkspc_01..."
}
```

```terraform
provider "anthropic" {
  platform             = "google_cloud"
  google_cloud_project = "my-project"
  workspace_id         = "wrkspc_01..."
}
```

For the resources that each platform supports, see [Resources on each cloud platform](https://platform.claude.com/docs/en/cli-sdks-libraries/sdks/terraform/behavior#resources-on-each-cloud-platform).

## Amazon Bedrock

Set `platform = "bedrock"` to manage Claude Managed Agents on Amazon Bedrock.
Only `anthropic_beta_bedrock_agent`, `anthropic_beta_bedrock_memory_store`, `anthropic_beta_bedrock_memory`, and their data sources are available there, and they aren't available on any other platform.

```terraform
provider "anthropic" {
  platform       = "bedrock"
  aws_region     = "us-east-1"
  aws_account_id = "123456789012"
  workspace_id   = "proj_example"
}
```

- **Credentials.** The provider uses the AWS default credential chain, or `aws_profile`, and stops if the credentials belong to another account. Unset `AWS_BEARER_TOKEN_BEDROCK`: Claude Managed Agents doesn't accept an Amazon Bedrock API key, so the provider stops if it's set.
- **Availability.** If your AWS account doesn't have Claude Managed Agents in `aws_region`, or the project doesn't exist, a run that reads or deletes a resource stops with `Cannot tell whether the resource exists` and keeps the resource in state.
- **Project.** `workspace_id` is the Amazon Bedrock project ID: `default` or a `proj_...` ID. It defaults to `default`, so adding or removing `workspace_id = "default"` changes nothing. The provider doesn't check that the project exists.
- **Other settings.** `organization_id`, `profile`, `api_key`, `auth_token`, and `base_url` aren't available. The provider ignores `ANTHROPIC_API_KEY`, `ANTHROPIC_AUTH_TOKEN`, and `ANTHROPIC_BASE_URL`, and stops if `ANTHROPIC_BEDROCK_BASE_URL` is set.
- **Unchecked accounts.** With `aws_account_id = "unchecked"`, the provider can't tell whether a resource belongs to another AWS account.

## Moving resources

A resource can't move to another platform, organization, cloud account, project, or region. Agents, skills, tunnels, and the other resources inside a workspace can't move to another workspace.
Recreate the resource in the new location, or remove it with `terraform state rm` and import one that already exists there.

If you change `organization_id` and the credentials to another organization, the run stops with `Resource belongs to another organization`.
The provider can't check this when `organization_id` is `unchecked`, for RBAC groups and their members, or for a resource that an earlier version created and nothing has updated since. Terraform can then plan to create the resource again in the new organization.

### Move a resource out of beta

Telemetry destinations, skills, RBAC groups, and RBAC group members can switch from the beta type to the type without `beta_`. To switch and keep the resource, with Terraform 1.8 or later:

1. Upgrade the provider and make any edits that its changelog lists.
2. Change the type in the `resource` block and in every reference to it.
3. Remove the `betas` argument, if the block sets it.
4. Add a `moved` block. Without one, Terraform tries to destroy the resource and create another.
5. Check that the plan has nothing to add, change, or destroy, and apply it before any other change. The one exception is a resource with a value that the configuration marks as sensitive, which plans an update that changes nothing.

```terraform
moved {
  from = anthropic_beta_telemetry_destination.example
  to   = anthropic_telemetry_destination.example
}
```

Terraform doesn't carry `sensitive` marks across a change of type. Until you apply the move, a plan that changes or destroys the resource shows the old value.

For a data source, change the type and remove `betas`. A `moved` block can't move a resource back to the beta type.

<!-- schema generated by tfplugindocs -->
## Schema

### Optional

- `api_key` (String, Sensitive) An API key or Admin API key. Can also be set with the `ANTHROPIC_API_KEY` environment variable (`ANTHROPIC_AWS_API_KEY` when `platform` is `aws`). Not available when `platform` is `google_cloud` or `bedrock`. Conflicts with `auth_token` and `profile`.
- `auth_token` (String, Sensitive) A bearer token, a Google access token when `platform` is `google_cloud`, or an API key when `platform` is `aws`. Can also be set with the `ANTHROPIC_AUTH_TOKEN` environment variable when `platform` is `anthropic`. Not available when `platform` is `bedrock`. Conflicts with `api_key` and `profile`.
- `aws_account_id` (String) The ID of the AWS account to manage. Required when `platform` is `aws` or `bedrock`. The provider stops if the credentials belong to another account. Set to `unchecked` to skip the check. When `platform` is `aws`, an API key requires `unchecked`.
- `aws_profile` (String) The AWS profile to sign requests with when `platform` is `aws` or `bedrock`. Defaults to the AWS default credential chain.
- `aws_region` (String) The AWS region of the workspace, or of Amazon Bedrock. Required when `platform` is `aws` or `bedrock`.
- `base_url` (String) The API base URL. Can also be set with the `ANTHROPIC_BASE_URL` environment variable. Conflicts with `profile`. Applies only when `platform` is `anthropic`.
- `betas` (List of String) Values to send in the `anthropic-beta` header for every resource and data source that has a `betas` attribute, in addition to that attribute's values.
- `google_cloud_location` (String) The Google Cloud location when `platform` is `google_cloud`. Defaults to `global`.
- `google_cloud_project` (String) The Google Cloud project ID. Required when `platform` is `google_cloud`.
- `organization_id` (String) The UUID of the organization to manage, shown in the Claude Console settings and by `ant auth status`. Required when `platform` is `anthropic` and not allowed otherwise. The provider stops if the credentials belong to another organization. Set to `unchecked` to skip the check.
- `platform` (String) Where to manage resources: `anthropic` (the default), `aws` for Claude Platform on AWS, `google_cloud` for Claude Models on Google Cloud (Anthropic managed), or `bedrock` for Amazon Bedrock.
- `profile` (String) The name of an `ant` CLI or workload identity federation profile. The block uses this profile and ignores `ANTHROPIC_API_KEY` and `ANTHROPIC_AUTH_TOKEN`. Conflicts with `api_key`, `auth_token`, and `base_url`. Applies only when `platform` is `anthropic`.
- `workspace_id` (String) The `wrkspc_...` ID of the workspace to manage. Required when `platform` is `aws` or `google_cloud`. An API key that isn't scoped to a workspace acts in this workspace. The provider stops if the credentials are for another workspace. Omit it for any other organization-level credential. When `platform` is `bedrock`, the Amazon Bedrock project ID instead: a `proj_...` ID, or `default` (used when unset). The provider doesn't check that the project exists.
